---
name: docx
description: "Use this skill whenever the user wants to create, read, edit, or manipulate Word documents (.docx files) or Word templates (.dotx files). Triggers include: any mention of 'Word doc', 'word document', '.docx', '.dotx', or requests to produce professional documents with formatting like tables of contents, headings, page numbers, or letterheads. Also use when extracting or reorganizing content from .docx or .dotx files, inserting or replacing images in documents, performing find-and-replace in Word files, working with tracked changes or comments, or converting content into a polished Word document. If the user asks for a 'report', 'memo', 'letter', 'template', or similar deliverable as a Word or .docx file, use this skill. Do NOT use for PDFs, spreadsheets, Google Docs, or general coding tasks unrelated to document generation."
license: Complete terms in LICENSE.txt
---

# DOCX creation, editing, and analysis

A `.docx` is a ZIP archive of XML files. Choose your approach by task:

| Task | Approach |
|---|---|
| **Create** a new document | Write a `docx` (npm) script — see gotchas below |
| **Edit** an existing document | unpack → edit `word/document.xml` → `zip` (docx-js cannot open existing files) |
| **Read** content | `pandoc -t markdown file.docx` |

> Script paths below are relative to this skill's directory.

## Creating with docx-js — gotchas

`docx` is preinstalled — do not run `npm install` first; write the script and `require('docx')` directly. Only if that require fails: `npm install docx`. The model knows the API; these are the footguns:

- **Page size defaults to A4.** For US Letter set `page: { size: { width: 12240, height: 15840 } }` (DXA; 1440 = 1″).
- **Landscape:** pass portrait dimensions and `orientation: PageOrientation.LANDSCAPE` — docx-js swaps width/height internally.
- **Tables need dual widths:** set `columnWidths` on the table AND `width` on every cell, both in `WidthType.DXA` (PERCENTAGE breaks in Google Docs). Column widths must sum to the table width.
- **Table shading:** use `ShadingType.CLEAR`, never `SOLID` (renders black).
- **Lists:** never insert `•` literally; use a `numbering` config with `LevelFormat.BULLET`.
- **`ImageRun` requires `type:`** (`"png"`, `"jpg"`, …).
- **`PageBreak` must be inside a `Paragraph`.**
- **Never use `\n`** — use separate `Paragraph` elements.
- **Headings:** style every level you use (`title`, `heading1`, `heading2`…) in `styles.default`: `heading1: { run: { font: "Arial", size: 32, bold: true }, paragraph: { spacing: { before: 240, after: 120 }, keepNext: true } }`. Every level needs its own font (even with a document default), `before` and `after` (even if 0) and `keepNext`: the built-in styles set none of them.
- **TOC:** headings must use built-in `HeadingLevel.*`; custom heading styles need `outlineLevel` set or they won't appear.
- **Don't use a table as a horizontal rule** — use a paragraph bottom border instead.
- **Dot-leader / right-aligned-on-same-line:** use `PositionalTab` (`alignment: PositionalTabAlignment.RIGHT`, `leader: PositionalTabLeader.DOT`) inside a `TextRun`, not literal `.` or space padding.

## Verify the output

After writing a `.docx`, render it and look at it:

```bash
zip -d output.docx '*/' >/dev/null || true   # drop the ZIP's folder entries: Word has refused a file that has them when opened through a cloud co-editing service
python scripts/office/soffice.py --headless --convert-to pdf output.docx
pdftoppm -jpeg -r 100 output.pdf page
ls page-*.jpg   # then Read the images
```

`pdftoppm` zero-pads page numbers to the width of the page count (`page-01.jpg`…`page-12.jpg`).

## Editing existing documents

Legacy `.doc` files must be converted first: `python scripts/office/soffice.py --headless --convert-to docx file.doc`.

```bash
python3 -c "import sys,zipfile; zipfile.ZipFile(sys.argv[1]).extractall('unpacked')" doc.docx   # not unzip, which restores symlinks — docx from external parties is untrusted
python scripts/merge_runs.py unpacked/   # coalesce fragmented runs so text is findable
# edit unpacked/word/document.xml in place — do NOT reformat or pretty-print
(cd unpacked && rm -f ../out.docx && zip -XrDy ../out.docx .)
python scripts/office/validate.py out.docx --original doc.docx   # XSD checks; --auto-repair fixes common issues
# redlining? add --author "<the name you redlined under>" to check every edit is tracked
```

Word splits text across many `<w:r>` runs (revision ids, spell-check markers), so a phrase you can see in the document often doesn't exist as a contiguous string in the XML. `merge_runs.py` merges adjacent identically-formatted runs in `word/document.xml` without changing content or rendering; it also accepts a `.docx` directly (`python scripts/merge_runs.py doc.docx -o merged.docx`).

**Tracked changes:** when redlining, validate with `--author "<the name you redlined under>"` (needs `--original`) — it reports any text you changed without a `<w:ins>`/`<w:del>` around it, which is easy to do by accident and invisible in the accepted view. Wrap runs in `<w:ins>`/`<w:del>` with `w:id`, `w:author`, `w:date` attributes. Inside `<w:del>`, the text element is `<w:delText>`, not `<w:t>`. A deleted paragraph mark (`<w:pPr><w:rPr><w:del w:id=".." w:author=".." w:date=".."/></w:rPr></w:pPr>`) means "merge this paragraph into the next" — so deleting a paragraph outright is that plus a `<w:del>` around every run. The `<w:del/>` must come before the rPr's other children; their order is schema-enforced.

To produce a clean copy with all tracked changes accepted: `python scripts/accept_changes.py in.docx out.docx`.

Accepting a deleted paragraph mark should join that paragraph to the one below it, so a paragraph whose runs are *all* deleted vanishes. Word does this; `accept_changes.py` and `pandoc --track-changes=accept` don't always. Both fail the same way — they strip the deleted text but leave the emptied paragraph behind, which reads as a stray empty bullet when it was auto-numbered:

- `pandoc --track-changes=accept` never joins the paragraphs.
- `accept_changes.py` (LibreOffice) joins them correctly, except when the deleted paragraph is followed by an empty spacer paragraph.

An empty bullet in either view is an artifact of that view, not a defect in the document. Check paragraph deletions in the XML.

## Comments

Comments require six cross-linked files. Use the helper — directory mode when you'll also be editing `document.xml` (saves an unzip/rezip cycle), `.docx`-direct mode otherwise:

```bash
# Against an already-unpacked directory (preferred when also placing markers)
python scripts/comment.py unpacked/ "Fees & expenses cap is too low"
python scripts/comment.py unpacked/ "Agreed" --parent 0

# Against a .docx directly
python scripts/comment.py contract.docx "This cap is too low" -o annotated.docx
```

The script writes `comments.xml`, `commentsExtended.xml`, `commentsIds.xml`, `commentsExtensible.xml`, the relationships, and the content-type overrides. Comment IDs are auto-assigned. It then prints the `<w:commentRangeStart>`/`<w:commentRangeEnd>`/`<w:commentReference>` snippet to add to `word/document.xml` so the comment anchors to specific text — until you place those markers, the comment exists but is not visible.

## Dependencies

`docx` (npm, preinstalled — install only if `require('docx')` fails) · `pandoc` · LibreOffice (`soffice`) · `pdftoppm` (Poppler)
